# commerce-agents

For agents working in this repo, commerce-builder plugin users included. The public
reference for commerce agents on Claude: a shopping agent and a merchant agent on three
paths each, four vertical examples, and a Claude Code plugin.

## Layout

- `commerce-common/commerce_common/`: what both roles share; its `__init__` lists the modules.
- `shopping-agent/core/shopping_agent/`: types, `StorefrontBackend`, config, prompt, `tools/`, gates, enrichment, executor.
- `merchant-agent/core/merchant_agent/`: the merchant equivalents, plus `changes.py` and `analysis.py`.
- `*/skills/`: five flows per role, one `SKILL.md` each.
- `*/runtime-messages-api/`: `ShoppingAgent`, `MerchantAgent`, the merchant analysis delegate.
- `*/runtime-agent-sdk/`: each agent as `ClaudeAgentOptions`, with a console.
- `*/managed-agents/`: the manifest directory (with the derived `system.md`) and the role's MCP server.
- `examples/demo_common/` and `examples/web-shared/`: what the verticals' APIs and web apps share; `examples/` is the npm workspace.
- `examples/<vertical>/`: `api/`, `data/`, `storefront-web/`, `merchant-web/`; ports 8000-8003, 3000-3003, 3100-3103.
- `plugins/commerce-builder/`: six skills, four commands; `.claude-plugin/marketplace.json` points at it.
- `docs/`: `safety.md`, `backends.md`, `deployment.md`. `scripts/`: install, demo, smoke, screenshots, check, deploy, verify.
- `tests/`: the suites that span packages (both roles on all three paths); each package keeps its own `tests/`.

`requirements.txt` installs the seven packages and their pinned dependencies (`requirements-dev.txt`
adds pytest and ruff); `scripts/install.sh` runs it.

## Design rules

- One model owns the conversation; a rule goes in a tool description, the prompt, or a skill by how often it applies.
- The static prompt and `tools[]` are the same bytes on every turn; per-request data goes in a fenced system message after the user's message, and history is append-only. A model before 5.5 gets a different loop (`docs/deployment.md`, "Earlier models").
- UI is presentation tool calls, validated and filled in on the server, streamed as `ui` events.
- Third-party content is fenced data; writes are provenance-gated and capped in code; `checkout` charges nothing; merchant writes apply only through host approval.
- Core is domain-neutral; a vertical adds UI through `PresentationExtension` and keeps the rest to itself.
- Each mechanism is defined once, in `commerce_common` or a role core, and shared by all three paths.

## Fictional and original

No real company, brand, product, or person appears: the only company is ACME and its
lines; every brand, prompt, schema, and figure is invented here. Two exceptions:
deployment and integration targets (the README's "MCP connectors" section; platform and
SDK names in `docs/deployment.md`, the README's deploying section, and the platform tests),
and CC0 category photos listed in the `IMAGE-CREDITS.md` beside them. When in doubt,
redesign rather than rename.

## Conventions

- Python 3.11+, `ruff` (root `ruff.toml`), `pytest` (root `pytest.ini`), type hints, `pydantic` schemas; web apps are Next.js and TypeScript.
- Skill descriptions name the request class, without sample utterances; tool descriptions say when the tool applies; examples stay schematic.
- A change to prompt text, a tool description, a skill, or a fence notice re-derives `system.md`; `scripts/check.py` compares them.
- Prose: plain declarative sentences; one term per thing; each fact once, naming its module; each role in its own terms; a README says what a thing is, how to run it, and where its interfaces are; no history, dates, or process narrative; cut before restyling.
- A new module updates this file and its README.

## Verify

```bash
ruff check . && ruff format --check . && pytest && python scripts/check.py
python scripts/verify_all.py          # adds deploy dry runs and web builds
```
