# Claude Commerce Agents

Two commerce agents built on Claude: a **shopping agent** a business embeds in its app for
customers, and a **merchant agent** its staff use to run the back office. Each is defined
once (prompt, skills, tool contracts, gates) and runs on the Messages API, the Claude Agent
SDK, and Managed Agents; four runnable verticals show both over the same libraries.

[The anatomy of effective commerce agents](https://claude.com/blog/the-anatomy-of-effective-commerce-agents)
explains the design decisions behind this repository. For customer stories, or to talk to
sales, see [claude.com/solutions/commerce](https://claude.com/solutions/commerce).

> [!NOTE]
> Every company, brand, product, and person here is fictional; the only company is ACME.
> Nothing places an order, charges a card, or changes a live listing: `checkout` renders
> the cart for the host to complete, and every merchant write is staged until a person
> approves it. Business rules, authorization, and compliance are the deployment's.

## Quick start: run the demos

Python 3.11+ and Node 22. Clone, install, add a key, run a vertical:

```bash
git clone https://github.com/anthropics/commerce-agents.git && cd commerce-agents
python3 -m venv .venv && source .venv/bin/activate
pip install -r requirements.txt       # the seven packages and their pinned dependencies
cp .env.example .env                  # add ANTHROPIC_API_KEY
(cd examples && npm ci)               # the eight web apps share one workspace
python scripts/run_demo.py retail     # API :8000 + storefront :3000
```

`--merchant` starts the portal instead of the storefront and `--all` starts both. The
verticals are `retail` (:3000, portal :3100), `travel` (:3001, :3101), `telecom` (:3002,
:3102), and `entertainment` (:3003, :3103); each README lists prompts to try on both surfaces.

## Quick start: build your own

The Claude Code plugin scaffolds an agent on these packages against your systems, or reviews
one you have. With the repo cloned as above (the plugin reads it as the reference):

```bash
claude plugin marketplace add anthropics/commerce-agents
claude plugin install commerce-builder@claude-commerce-agents
claude
/scaffold-commerce-agent a shopping assistant for our store
```

The command asks about your stack, plays the plan back, and builds the project; `/add-commerce-flow`
and `/author-commerce-evals` continue from there, and `/review-commerce-agent` starts from an agent
that already exists ([`plugins/commerce-builder/`](plugins/commerce-builder/)). Each command also
runs when a request matches its description, so naming it is optional.

## The two agents

The **shopping agent** searches, compares, plans, fills the cart, answers order and policy
questions, and remembers what a customer tells it. Its five flows are the skills in
[`shopping-agent/skills/`](shopping-agent/skills/); a deployment implements
[`StorefrontBackend`](shopping-agent/core/shopping_agent/backend.py) over its catalog,
cart, order, and policy systems.

The **merchant agent** explains performance, maintains listings, acts on inventory and order
alerts, prices and promotes, and drafts campaigns; every write is a staged change the host's
approval surface applies. Its five flows are the skills in [`merchant-agent/skills/`](merchant-agent/skills/);
a deployment implements [`MerchantBackend`](merchant-agent/core/merchant_agent/backend.py) over
its analytics, catalog, inventory, pricing, and campaign systems.

## Layout

| Directory | Contents | pip package, `import` name |
|---|---|---|
| [`commerce-common/`](commerce-common/) | What both roles share: config, fencing, memory, skills, grounding, presentation, executor frame, events | `commerce-common`, `commerce_common` |
| [`shopping-agent/core/`](shopping-agent/core/) | Shopping types, `StorefrontBackend`, prompt, tool contracts, gates, executor | `shopping-agent-core`, `shopping_agent` |
| [`shopping-agent/runtime-messages-api/`](shopping-agent/runtime-messages-api/) | `ShoppingAgent`, the turn loop on the Messages API | `shopping-agent-runtime`, `shopping_agent_runtime` |
| [`shopping-agent/runtime-agent-sdk/`](shopping-agent/runtime-agent-sdk/) | The shopping agent on the Agent SDK, with a console | `shopping-agent-sdk`, `shopping_agent_sdk` |
| [`shopping-agent/managed-agents/`](shopping-agent/managed-agents/) | Manifest and storefront MCP server for Managed Agents | — |
| [`merchant-agent/core/`](merchant-agent/core/) | Merchant types, `MerchantBackend`, prompt, tool contracts, change guardrails, gates, executor | `merchant-agent-core`, `merchant_agent` |
| [`merchant-agent/runtime-messages-api/`](merchant-agent/runtime-messages-api/) | `MerchantAgent` and the analysis delegate on the Messages API | `merchant-agent-runtime`, `merchant_agent_runtime` |
| [`merchant-agent/runtime-agent-sdk/`](merchant-agent/runtime-agent-sdk/) | The merchant agent on the Agent SDK, with an approving console | `merchant-agent-sdk`, `merchant_agent_sdk` |
| [`merchant-agent/managed-agents/`](merchant-agent/managed-agents/) | Manifest, merchant MCP server, scheduled digest for Managed Agents | — |
| [`examples/`](examples/) | Four verticals, shared host code (`demo_common/`), shared web code (`web-shared/`) | — |
| [`plugins/commerce-builder/`](plugins/commerce-builder/) | The Claude Code plugin | — |
| [`docs/`](docs/) | `safety.md` (enforced rules), `backends.md` (mapping your systems), `deployment.md` (other platforms) | — |
| [`tests/`](tests/) | Cross-package suites; each package also has its own `tests/` | — |
| [`scripts/`](scripts/) | `install.sh`, `run_demo.py`, `smoke_chat.py`, `screenshot_tour.py`, `check.py`, `deploy_managed_agent.sh`, `verify_all.py` | — |

## Three ways to run an agent

**Messages API.** The reference loop; the examples are host applications around it:

```python
from pathlib import Path

from shopping_agent import ShoppingAgentConfig
from shopping_agent_runtime import ShoppingAgent

agent = ShoppingAgent(backend=your_backend, skills_dir=Path("shopping-agent/skills"),
                      config=ShoppingAgentConfig(brand_name="Your Store"))
async for event in agent.stream_turn(messages, session, state):
    ...   # text_delta, tool_call, ui, cart_update (change_update on the merchant side), turn_complete
await agent.update_memory(messages, session)   # memory extraction; this path only
```

The example hosts take the session id in an `X-Session-Id` header.

**Agent SDK.** The same prompt, skills, and tools, with the SDK running the loop; nothing
runs after the turn:

```bash
python shopping-agent/runtime-agent-sdk/main.py --once "a two-person tent under $250"
python merchant-agent/runtime-agent-sdk/main.py          # approves staged changes with y/N
```

**Managed Agents.** A hosted agent over the same skills and contracts, calling your MCP server:

```bash
scripts/deploy_managed_agent.sh shopping-agent/managed-agents/shopping-agent   # or merchant-agent/...; --live deploys
```

## Safety

Fencing, provenance gates, caps, memory validation, and the merchant approval gate run
inside the tool call and hold on all three paths; the analysis budgets and memory extraction
are runtime features. [`docs/safety.md`](docs/safety.md) lists each rule with its
module and paths, and what a deployment adds first; the examples have no authentication and
the MCP servers bind to loopback.

## Verticals

| Example | Storefront | Portal |
|---|---|---|
| [`examples/retail/`](examples/retail/) ACME | Search, comparison, plans, cart, checkout, memory over the built-in components | Digest, staged restocks and listing fixes, analysis delegate over a SQL view |
| [`examples/travel/`](examples/travel/) ACME Travel | Date-bound inventory and a `present_itinerary` extension | Occupancy calendar and date-window rate moves |
| [`examples/telecom/`](examples/telecom/) ACME Mobile | Account context, plan matrix, server-authored fee disclosures | Plan mix, price moves that state the lines affected, protected regulated fees |
| [`examples/entertainment/`](examples/entertainment/) ACME Tickets | Timed holds, waitlists, transfers, venue map, all-in fee disclosures | Event pacing, hold releases that add real capacity, fee-preserving price moves |

Each example's README has a `Try` section: the turns `scripts/smoke_chat.py` runs, and single
prompts with what a good answer does.

## Verify

```bash
ruff check . && ruff format --check . && pytest && python scripts/check.py
python scripts/verify_all.py                        # the line above plus deploy dry runs and web builds
python scripts/smoke_chat.py --vertical travel      # one live conversation; needs a key
```

`requirements-dev.txt` adds pytest and ruff. CI installs from it on two Python versions,
builds the eight web apps, and checks that the package names stay unregistered on the
public index (the pin files install them from their directories, never from the index). To confirm caching, read
`cache_read_input_tokens` from `turn_complete`, or the line each model call logs on its
runtime's logger: zero on a second turn means the prefix changed.

## Deploying elsewhere

The runtimes take any `anthropic` client as `client=` and the SDK runtimes take the platform
from the CLI environment; [`docs/deployment.md`](docs/deployment.md) covers GCP Vertex AI, AWS Bedrock, Microsoft Foundry, and gateways.

## MCP connectors

None ship; both agents reach your systems through the backend interfaces. Where an official
connector is the source of record, it is the integration target: analytics warehouses (Snowflake,
BigQuery, Databricks, Amplitude), finance (Stripe, Square, PayPal, QuickBooks), delivery (Slack, Google Drive, Gmail).
A commerce platform's own MCP server for catalog, cart, or checkout is called from a backend
method server-side; on Managed Agents the manifest mounts it beside the role's server, and the
provenance gates stay in front of every write.

## Making it yours

- **Backend methods.** Each one calls your service server-side with the
  credential your host holds for the session; the model reads only the result. A flow whose
  steps have a fixed order enforces that order in the backend.
- **Read the backend guide.** [`docs/backends.md`](docs/backends.md) walks through
  identity and credentials, ordered flows, checkout, products with options, and figures
  your platform cannot supply.
- **The same interface covers other business shapes.** On a marketplace, seller is a search
  dimension and the merchant agent acts for the operator the session names. With account or
  contract pricing, the price quoted is the session account's. With no checkout of your
  own, turn the cart off or hand it to a quote, a purchase order, or a hosted checkout URL.
- **Checkout hands off.** The checkout card links to your own checkout route, or to the
  platform's hosted checkout URL (one per seller on a marketplace). The backend returns the
  URL and the host renders it; the model never sees it.
- **Start small.** A shopping pilot implements search and product details and stubs the
  rest; a stubbed method returns an unavailable result and changes no prompt bytes. A
  merchant pilot implements the eight read methods and has the writes refuse; digests and
  metrics then run with no write path.
- **Switch off what you do not have.** A system the business lacks entirely (no cart on a
  referral surface, no order tracking) is an `enable_*` switch turned off, which removes its
  tools, prompt lines, and grounding rule on every path; park the flows that need it under
  `skills/_staged/`. The merchant config has the same switches for listing edits, inventory,
  pricing, and campaigns.
- **Add your own.** A flow is a directory with a `SKILL.md` under either `skills/`. Domain
  UI is a `PresentationExtension` (the verticals ship seven). `brand_name`,
  `assistant_name`, and `brand_voice` on either config set the identity.

## License

Copyright 2026 Anthropic PBC. Licensed under the [Apache License 2.0](./LICENSE).
This is a reference implementation; it is not maintained and does not accept contributions.
